# MCP tunnels
Source: https://claude.com/docs/connectors/mcp-tunnels/overview

MCP tunnels connect Claude to MCP servers inside your private network. The documentation has moved to the Claude Platform docs.

The MCP tunnels documentation has moved to [MCP tunnels in the Claude Platform docs](https://platform.claude.com/docs/en/agents-and-tools/mcp-tunnels/overview).